---
title: Claude Opus 5.5
url: https://platform.claude.com/docs/en/models/opus-5-5/overview
description: "Claude Opus 5.5 reference: lifecycle status, model IDs on every platform, context window, output limits, pricing, and migration resources. Claude Opus 5.5 is a legacy model; Claude Opus 5.6 is the current Opus model."
---

**Legacy.** Released September 22, 2026.

Although Claude Opus 5.5 is still available, you should consider migrating to Claude Opus 5.6. [See Claude Opus 5.6](https://platform.claude.com/docs/en/models/opus-5-6/overview) · [Migrate to Claude Opus 5.6](https://platform.claude.com/docs/en/models/opus-5-6/migration-guide#migrating-from-claude-opus-5-5)

Model ID: `claude-opus-5-5`

Context window: 1M tokens · Max output: 128K tokens · Input pricing: $4 / MTok · Output pricing: $20 / MTok

[Announcement](https://www.anthropic.com/claude-opus-5-5)

## How it compares to the current lineup

| Model | Context | Max output | Price / MTok | Thinking | Default effort | Knowledge cutoff |
| :---- | :---- | :---- | :---- | :---- | :---- | :---- |
| [Claude Fable 5.2](https://platform.claude.com/docs/en/models/fable-5-2/overview) | 1M | 128K | $8 / $40 | Adaptive (always on) | `high` | Jun 2026 |
| [Claude Opus 5.6](https://platform.claude.com/docs/en/models/opus-5-6/overview) | 1M | 128K | $4 / $20 | Adaptive (always on) | `medium` | Oct 2026 |
| **Claude Opus 5.5** (this model) | 1M | 128K | $4 / $20 | Adaptive (always on) | `medium` | Jun 2026 |
| [Claude Sonnet 5.6](https://platform.claude.com/docs/en/models/sonnet-5-6/overview) | 1M | 128K | $2 / $10 | Adaptive (always on) | `medium` | Oct 2026 |
| [Claude Haiku 5.5](https://platform.claude.com/docs/en/models/haiku-5-5/overview) | 1M | 128K | From $0.10 / $0.50 | Adaptive | `medium` | Jun 2026 |

* **Context:** 1M tokens is roughly 555k words or 2.5M Unicode characters on the current tokenizer (introduced with Claude Opus 4.7); models before it fit about 750k words in 1M tokens. 200k tokens is roughly 150k words.
* **Max output:** Synchronous Messages API limit. On the Message Batches API, Claude Opus 5.5, Claude Opus 5, Claude Sonnet 5.5, Claude Sonnet 5, Claude Haiku 5.5, Claude Opus 4.8, Claude Opus 4.7, Claude Opus 4.6, and Claude Sonnet 4.6 support up to 300k output tokens with the output-300k-2026-03-24 beta header.
* **Price / MTok:** Input / output, base price per million tokens. Batch API requests are 50% off; prompt caching reads cost 10% of the base input price (2.5% on Claude Fable 5.2, Claude Mythos 5.2, Claude Fable 5.1, and Claude Mythos 5.1, 5% on Claude Opus 5.6, Claude Opus 5.5, Claude Sonnet 5.6, and Claude Sonnet 5.5). See Pricing for the full list.
* **Thinking:** Adaptive thinking lets the model decide how much to think, steered by effort. Extended thinking is the manual budget\_tokens mode on earlier models.
* **Default effort:** The effort parameter’s default on the Claude API. Models without a value don’t support the parameter.
* **Knowledge cutoff:** Reliable knowledge cutoff: the date through which the model’s knowledge is most extensive and reliable.

## Specifications

### Model IDs

| Platform | Model ID |
| :---- | :---- |
| Claude API | `claude-opus-5-5` |
| [Amazon Bedrock](https://platform.claude.com/docs/en/build-with-claude/claude-in-amazon-bedrock) | `anthropic.claude-opus-5-5` |
| [Amazon Bedrock (bedrock-runtime)](https://platform.claude.com/docs/en/build-with-claude/claude-on-amazon-bedrock-legacy) | `global.anthropic.claude-opus-5-5` |
| [Claude Models on Google Cloud (Google managed)](https://platform.claude.com/docs/en/build-with-claude/claude-models-on-google-cloud/google-managed) | `claude-opus-5-5` |
| [Microsoft Foundry](https://platform.claude.com/docs/en/build-with-claude/claude-in-microsoft-foundry) | `claude-opus-5-5` |
| [Claude Platform on AWS](https://platform.claude.com/docs/en/build-with-claude/claude-platform-on-aws) | `claude-opus-5-5` |
| [Claude Models on Google Cloud (Anthropic managed)](https://platform.claude.com/docs/en/build-with-claude/claude-models-on-google-cloud/anthropic-managed) | `claude-opus-5-5` |

### Pricing

| Feature | Value |
| :---- | :---- |
| Input | $4 / MTok |
| Output | $20 / MTok |
| [5m cache write](https://platform.claude.com/docs/en/build-with-claude/prompt-caching) | $5 / MTok |
| [1h cache write](https://platform.claude.com/docs/en/build-with-claude/prompt-caching) | $8 / MTok |
| [Cache read](https://platform.claude.com/docs/en/build-with-claude/prompt-caching) | $0.20 / MTok |
| [Batch API](https://platform.claude.com/docs/en/build-with-claude/batch-processing) | 50% discount on input and output |

[Full price list](https://platform.claude.com/docs/en/about-claude/pricing)

### Capabilities

| Feature | Value |
| :---- | :---- |
| [Context window](https://platform.claude.com/docs/en/build-with-claude/context-windows) | 1M tokens |
| Max output | 128K tokens |
| [Max output (Batch API, beta)](https://platform.claude.com/docs/en/build-with-claude/batch-processing#extended-output-beta) | 300K tokens |
| [Thinking](https://platform.claude.com/docs/en/build-with-claude/thinking) | Adaptive (always on) |
| [Default effort](https://platform.claude.com/docs/en/build-with-claude/effort) | `medium` |
| Input → output | Text and images → text |
| Reliable knowledge cutoff | Jun 2026 |
| Training data cutoff | Jun 2026 |

### Availability

| Feature | Value |
| :---- | :---- |
| [Status](https://platform.claude.com/docs/en/about-claude/model-deprecations) | Active (legacy) |
| Released | September 22, 2026 |
| Retirement | Not sooner than September 22, 2027 |
| Platforms | Claude API, [Amazon Bedrock](https://platform.claude.com/docs/en/build-with-claude/claude-in-amazon-bedrock), [Amazon Bedrock (bedrock-runtime)](https://platform.claude.com/docs/en/build-with-claude/claude-on-amazon-bedrock-legacy), [Claude Models on Google Cloud (Google managed)](https://platform.claude.com/docs/en/build-with-claude/claude-models-on-google-cloud/google-managed), [Microsoft Foundry](https://platform.claude.com/docs/en/build-with-claude/claude-in-microsoft-foundry), [Claude Platform on AWS](https://platform.claude.com/docs/en/build-with-claude/claude-platform-on-aws), [Claude Models on Google Cloud (Anthropic managed)](https://platform.claude.com/docs/en/build-with-claude/claude-models-on-google-cloud/anthropic-managed) |

## Good to know

* Adaptive thinking is always on and can’t be turned off. Control thinking depth with the [effort parameter](https://platform.claude.com/docs/en/build-with-claude/effort).
* On the [Message Batches API](https://platform.claude.com/docs/en/build-with-claude/batch-processing#extended-output-beta), Claude Opus 5.5 supports up to 300k output tokens with the `output-300k-2026-03-24` beta header.
* The minimum cacheable prompt length is 512 tokens. See [Prompt caching](https://platform.claude.com/docs/en/build-with-claude/prompt-caching#cache-limitations).
* Query limits and capabilities programmatically with the [Models API](https://platform.claude.com/docs/en/api/models/list).

## Resources

<CardGroup cols={3}>
  <Card title="Migrate to Claude Opus 5.6" icon="arrows-left-right" href="https://platform.claude.com/docs/en/models/opus-5-6/migration-guide#migrating-from-claude-opus-5-5">
    What changes when moving from Claude Opus 5.5 to Claude Opus 5.6.
  </Card>

  <Card title="Claude Opus 5.6" icon="arrow-right" href="https://platform.claude.com/docs/en/models/opus-5-6/overview">
    The current Opus model: overview, specs, and resources.
  </Card>

  <Card title="Prompting Claude Opus 5.5" icon="lightbulb" href="https://platform.claude.com/docs/en/build-with-claude/prompt-engineering/prompting-claude-opus-5-5">
    Behavioral differences and prompting patterns specific to Claude Opus 5.5.
  </Card>

  <Card title="Fast mode" icon="lightning" href="https://platform.claude.com/docs/en/build-with-claude/fast-mode">
    Faster output from Claude Opus 5.5 at premium pricing.
  </Card>
</CardGroup>

## Reference

<CardGroup cols={3}>
  <Card title="System prompt" icon="text" href="https://platform.claude.com/docs/en/release-notes/system-prompts/claude-opus-5-5">
    The system prompt Claude Opus 5.5 uses on claude.ai and the Claude apps.
  </Card>

  <Card title="System card" icon="file" href="https://www.anthropic.com/claude-opus-5-5-system-card">
    Safety evaluations and deployment decisions for Claude Opus 5.5.
  </Card>

  <Card title="Pricing" icon="coins" href="https://platform.claude.com/docs/en/about-claude/pricing">
    Full price list, including batch discounts and prompt caching rates.
  </Card>

  <Card title="Model IDs and versioning" icon="fingerprint" href="https://platform.claude.com/docs/en/about-claude/models/model-ids-and-versions">
    How model IDs, aliases, and pinned snapshots work.
  </Card>

  <Card title="Model deprecations" icon="clock" href="https://platform.claude.com/docs/en/about-claude/model-deprecations">
    Lifecycle status and retirement commitments for every Claude model.
  </Card>
</CardGroup>